# Settings Examples

Example Claude Code settings files, primarily intended for organization-wide deployments. Use these as starting points — adjust them to fit your needs.

These may be applied at any level of the [settings hierarchy](https://code.claude.com/docs/en/settings#settings-files), though certain properties only take effect if specified in enterprise settings (e.g. `strictKnownMarketplaces`, `allowManagedHooksOnly`, `allowManagedPermissionRulesOnly`).


## Configuration Examples

> [!WARNING]
> These examples are community-maintained snippets which may be unsupported or incorrect. You are responsible for the correctness of your own settings configuration.

| Setting | [`settings-lax.json`](./settings-lax.json) | [`settings-strict.json`](./settings-strict.json) | [`settings-bash-sandbox.json`](./settings-bash-sandbox.json) |
|---------|:---:|:---:|:---:|
| Disable `--dangerously-skip-permissions` | ✅ | ✅ | |
| Block plugin marketplaces | ✅ | ✅ | |
| Block user and project-defined permission `allow` / `ask` / `deny` | | ✅ | ✅ |
| Block user and project-defined hooks | | ✅ | |
| Deny web fetch and search tools | | ✅ | |
| Bash tool requires approval | | ✅ | |
| Bash tool must run inside of sandbox | | | ✅ |

## Tips
- Consider merging snippets of the above examples to reach your desired configuration
- Settings files must be valid JSON
- Before deploying configuration files to your organization, test them locally by applying to `managed-settings.json`, `settings.json` or `settings.local.json`
- The `sandbox` property only applies to the `Bash` tool; it does not apply to other tools (like Read, Write, WebSearch, WebFetch, MCPs), hooks, or internal commands

## Deploying via MDM

To distribute these settings as enterprise-managed policy through Jamf, Iru (Kandji), Intune, or Group Policy, see the deployment templates in [`../mdm`](../mdm).

## HIPAA deployments

For an organization that has the HIPAA configuration applied, [`settings-hipaa.json`](./settings-hipaa.json) and [`managed-mcp-hipaa.json`](./managed-mcp-hipaa.json) are a fuller `managed-settings.json` and `managed-mcp.json` pair with sandboxing, a network allowlist, credential protections, and local data retention. [`README-hipaa.md`](./README-hipaa.md) explains each choice and what to edit before deploying.

## Full Documentation

See https://code.claude.com/docs/en/settings for complete documentation on all available managed settings.
